# Browser Toolset Quickstart

The minimal CDP example of Claude's browser toolset (`browser_toolset_20260801`), in Python and TypeScript. You declare one toolset entry in `tools`. The model calls each browser action (`navigate`, `read_page`, `left_click` and the rest) as its own tool, and a driver runs those calls in a browser.

The driver is a few hundred lines. It drives one Chromium tab over the Chrome DevTools Protocol (CDP) and implements five of the toolset's tools. It shows the interface. It is not production code.

| File | What it is |
| --- | --- |
| `run.py` / `run.ts` | The quickstart: builds the example driver, hands it to the tool runner and prints the model's messages. Start here. |
| `exercise.py` / `exercise.ts` | The same toolset driven without a model: sends the calls a model would send against a local page and prints what the model would see. |
| `cdp_browser.py` / `cdp-browser.ts` | The example driver: a subclass of the SDK's abstract browser toolset, one Chromium tab over raw CDP. |

> [!WARNING]
> The pages the model visits affect what it does next. Run this against a throwaway browser profile inside a sandbox with egress controls, not against your everyday browser.
>
> Before you point it at anything else, read "Running a browser toolset safely" in the SDK's tool helper docs: [Python](https://github.com/anthropics/anthropic-sdk-python/blob/main/browser-toolset.md#running-a-browser-toolset-safely), [TypeScript](https://github.com/anthropics/anthropic-sdk-typescript/blob/main/browser-toolset.md#running-a-browser-toolset-safely).

## Install

You need:

- an Anthropic API key in `ANTHROPIC_API_KEY`;
- an Anthropic SDK with the browser toolset helpers: `anthropic` 2.0 or later in Python (`anthropic.tools.browser`), `@anthropic-ai/sdk` 1.0 or later in TypeScript (`@anthropic-ai/sdk/helpers/beta/toolsets`). `requirements.txt` and `package.json` pin them;
- Python 3.10+ or Node.js 20+;
- a Chromium binary, from `CHROME_PATH` or `google-chrome` / `chromium` on your `PATH`. Ubuntu's snap-packaged Chromium cannot open a profile under `/tmp`. Install Google Chrome's `.deb`, or point `CHROME_PATH` at a non-snap build.

```bash
cd browser-toolset/python
python -m venv .venv && source .venv/bin/activate
pip install -r requirements.txt
```

```bash
cd browser-toolset/typescript
npm install
```

## Run

```bash
python run.py "Open example.com and tell me the heading"          # Python
npm run start -- "Open example.com and tell me the heading"       # TypeScript
```

The whole command line is the task. `run.ts` reads no options, so even `--help` goes to the model. `run.py` answers `--help` itself.

It prints each of the model's messages as it arrives: its tool calls, then its final answer. `run` uses only the SDK's abstract toolset, so another driver works the same way: build it, pass it in `tools`, loop over the tool runner, and close it when the loop ends.

`run` passes the toolset an example URL policy (`example_policy` in `run.py`, `examplePolicy` in `run.ts`) that admits only http(s) pages on the hosts in `ALLOWED_DOMAINS`, subdomains included, and the empty tab. It shows where a policy goes. It is not a production policy. The SDK guide linked above covers what yours needs.

A `confirm` hook, which asks a person before a tool runs, goes in the same place: the toolset's `confirm` option. The example driver enables no tool that needs one.

| Variable | Effect |
| --- | --- |
| `ALLOWED_DOMAINS` | Comma-separated hosts the model may visit, subdomains included. Default: `example.com,iana.org`. Set but empty, it admits no host. |
| `HEADLESS` | Set to `0` to watch the browser. Chromium opens with two tabs: its own blank start-up tab and the one the driver works in. |
| `CHROME_PATH` | A specific Chromium binary. |
| `MODEL` | The model to run. |

## Exercise the toolset without a model

`exercise` needs no API key. It serves a small page on localhost and launches the driver with a policy that admits only that page. Then it sends the calls a model would send, through the entry point the tool runner uses:

```bash
python exercise.py        # Python
npm run exercise          # TypeScript
```

It prints each `tool_result` as the model would see it. Four calls are answered: `navigate`, `read_page`, a `left_click` on a `ref_N` from the read, and `get_page_text`, which shows what the click did. Two are refused with `is_error`: a `navigate` to the same page by `127.0.0.1`, and a `wait` longer than 30 seconds. It exits non-zero if any call comes back differently.

## What the example driver implements, and what it leaves out

Implemented: `navigate` (to a URL; returns once the document is parsed), `read_page` (headings, links, buttons and form controls, each with a `ref_N`), `left_click` (by ref or by coordinate), `get_page_text` and `wait`, plus the `browser_state` report of its one tab. The SDK supplies the rest: the tool schemas, the URL checks that wrap your policy, the refusal of tools the driver doesn't implement, and the tool runner.

Left out:

- every other tool: screenshots, scrolling, typing, form input, find, tabs, uploads and downloads, console and network reads, JavaScript execution;
- modifier keys on clicks and more than one tab;
- a page that stops answering, including one that opens a dialog (alert, confirm, prompt): every later call, navigate included, fails after 60 seconds;
- request interception. The URL policy judges the address the model asks for, not the browser's own requests. A redirect, or an image or script on an allowed page, can still reach a host the policy would refuse. Block those with egress rules;
- a page that replaces itself by script before its document is parsed: `navigate` then waits for a document that never arrives and gives up after 30 seconds;
- a click, or a page script, that starts a navigation: the next read can fail once or read the old page, and the model reads again or waits;
- cleanup after Ctrl-C: in TypeScript the temporary profile directory is left behind.

A production driver needs most of this list. The SDK guide linked above covers each part.
